# privacy

The context hands the model the signed-in account's address to identify the
user, and tool output shows it [git's](#gits-address). This mod keeps either
from going out as a client's identity, and says [who reads the
account's](#who-reads-the-identity) through `$.session.identity()`. Its
`tool.check` hook reads each tool as below. The address counts
in any case or percent-encoded.

- **Bash, PowerShell, Monitor:** the whole input, and the text of each script its
  `command` names outside a git or gh command, are refused if they hold the address
  and a word that declares who is calling. A line that only touches files reads none.
- **Any other tool the `shellTools` option names:** the whole input, and the text of
  each script named anywhere in it, by the same test. Up to `MOST_NAMED_TOOLS` names.
- **Write, Edit, NotebookEdit:** what is being written, by the same test. Not the
  path. An Edit is refused only when `new_string` meets the test and `old_string`
  doesn't, since carrying over a line the file already holds adds nothing.
- **WebFetch:** the address in `url` is refused with no second word, since the URL
  is what goes out.
- **`mcp__*`:** the whole input, keys included, by the same test. If the tool's full
  name includes `mail`, `message`, `draft` or `event`, `sec.gov` and `browse-edgar`
  don't count, since a link in a message isn't a request to the site. A settings
  `mcp_tool` hook's own call passes.

A word that declares who is calling is one of:

- A User-Agent: `USER_AGENT_WORD` (`User-Agent`, `user_agent`, `--user-agent`,
  `-UserAgent`, a prefix of those flags, `UA=`) or `CLIENT_FLAGS` (`curl -A`,
  `wget -U`, and `-User` for PowerShell's web commands and Windows PowerShell's
  `curl` and `wget` aliases of them, with PowerShell's other dashes too, the en
  dash, em dash and horizontal bar).
- `IDENTITY_WORD`: `set_identity`, `identity=` (so `EDGAR_IDENTITY=`), `--identity`,
  `mailto=`, and site words that catch an address given by position, as in
  `Downloader("Acme", address)`: `sec_edgar`, `edgartools`, `browse-edgar`, `from
  edgar import`, `import edgar` and `sec.gov`. A bare `edgar` does not count, since
  a person's name or home folder can be one.
- A `From` header: `FROM_FLAG` (`-H "From: ..."`), or `FROM_KEY` (a quoted `"From"`
  key) after the word `headers`, so a mail API's body passes.

`COMPUTED_ADDRESS` counts as the address beside any of these words on its own line:
`git config user.email` in its usual spellings, unless it is given a value to set,
`$GIT_AUTHOR_EMAIL` and `$GIT_COMMITTER_EMAIL`, and the names of the two variables
that can hold the address in a cloud session, however the line reads them:
`CLAUDE_CODE_USER_EMAIL` and `CCR_SESSION_ACCOUNT_EMAIL`. The address itself counts
with a word anywhere in the text.

Scripts are found by a word match, not a parser: relative names with a script's
extension, and `./name` with no extension, up to `MOST_SCRIPTS` per line, one level
only. This closes a script made any way and then run. Only the line a shell tool
runs is searched, not a field such as `description`. A git command is taken out of
it first: from a first word `git`, after any `VAR=value` assignments, to the next
`&`, `|`, `;` or newline, with whole quotes and a heredoc to its closing word. So
neither `git add fetch.py` nor a multi-line commit message that names it is refused
for what the script holds. A heredoc that isn't git's, such as `bash <<EOF`, stays
searched. Any other spelling of git is read like any other line: `"git"`, `(git`,
`env X=1 git`, `git.exe` and `NAME="Jo Smith" git add`. A gh command is taken out
the same way, so a pull request body may name a script. The hook runs before any
approval, so it follows no link that its walk sees: it walks each name's components
from the working directory with `$.fs.list`, and reads a plain file only if none is
a link. A link swapped in between by a process already writing the folder isn't
covered. A file that cannot be read (missing, over 4 MiB, a network path) holds nothing, and
the call goes on. One that the engine could not hold as its rules checked it (`UNHELD`, `RULES_MOVED`) is
refused, in words of its own.

A line only touches files where every command starts with git or another of
`TOUCH_WORDS` (`gh`, `cat`, `sed`, `mv`, `chmod`, linters, formatters, test runners,
`Get-Content`), by git's own pattern, heredocs included, after plain `VAR=value`
assignments and one `python -m`, `uv run`, `npx` or `bunx`. A bare word only, so not
`./cat`. A line isn't exempt if it holds a backtick, `$(` other than `$(cat <<`, `<(`,
`>(`, `@(`, `<<<`, a separator on a heredoc's opening line, a quote or `<<` in a
comment, or in PowerShell a backslash right before `;`, `|`, `&`, `"` or a newline.
Any other line is read as above, so `mv fetch.py g.py && python3 g.py` is refused.

The refusal raises no prompt, whoever is there and whatever the permission mode.
`REFUSAL` tells the model to use a generic client name, and to ask the person if a
site needs a real contact. To send this address, the person sets it themselves in
an environment variable the script reads, or runs the command themselves with
`!`, which calls the shell tool with no permission check. A saved allow rule and
auto mode's classifier do not clear the refusal. A deny beneath keeps its own
reason.

The test is two word matches over the whole text. There is no parser, on purpose:
it keeps the test simple. So a call that sets a User-Agent and sends the address
elsewhere is refused, and so is one that only mentions a word beside the address
(`git log --author=<address> --grep=sec.gov`), one that touches a script holding
both on a line that isn't exempt (`sudo rm fetch.py`, `python3 ok.py && cat
fetch.py`), a script with the address in an `@author` tag,
`curl` on one line and `grep -A` on another, a file written with a sign-off line and
the word User-Agent, or real curl's `-user` (`-u ser`). Those false refusals are
accepted for simplicity.

## Git's address

The person's own `git config user.email`, the repository's, `GIT_AUTHOR_EMAIL` and
`GIT_COMMITTER_EMAIL` each meet the same words on the same tools, with or without an
account, but for the git and gh commands of a shell tool's `command`. Those are taken
out first, so a commit, a trailer or `git log --author` passes, and a `curl -A` after
it does not. Any other spelling of git, as above, is read like any other line. With
no account, `COMPUTED_ADDRESS` still counts beside a word outside those commands,
where it is outside them too or piped out of one. An address equal to the account's
is left to the account's test. A no-reply address, or a value that isn't
`name@dotted.domain`, is ignored.

Unlike the account's, git's address counts only with a word on its own line, or on
a line that names a variable set to it (`ASSIGNED`), since files hold it as their
author's. A line that ends in `:`, `=`, `(`, `+` or a backslash
runs on into the next. For a quoted `"From"` key, `headers` counts from anywhere.

The hook runs before any approval, so git opens no repository. It is started with
`NO_REPOSITORY` as its `--git-dir`, and answers from the person's global and system
settings. The repository's address is read as text from `.git/config` at the project
root, by the scripts' walk, only where `.git` is a plain folder and `config` a plain
file. Each `email = value` line counts, in any section, up to the last
`MOST_EMAIL_LINES`. No include and no pointer is followed.

They are asked only of a call whose text holds an `@` and a word, or a fetch whose URL
holds an `@`, after the account's test, and anew each time. A read that fails, that
the host or another plugin refuses, or that outlasts `GIT_TIMEOUT_MS` counts as no
address, and so does a file the engine could not hold. Where git did not run to its
end, the file is not read.

## What passes

This is a courtesy against a well-meaning model, not a boundary. These pass, and
leave the machine if the call sends them:

- The address with no word beside it: a URL, a request body or `curl -u` on a
  shell line, an MCP field such as a calendar invite, or a file such as package
  metadata or an `@author` tag.
- A positional address to a library with no identity word and no named site:
  `Client("Acme", address)`, or a site named only by a bare `edgar`.
- A quoted `"From"` key in a text that never says `headers`.
- A value read while a script runs: `settings.json`, or `$(cat contact.txt)`. A
  hook sees only the text it is given.
- A run-time read on one line and the word on another: `EMAIL=$(git config
  user.email)`, then `curl -A "$EMAIL"`.
- Git's address on one line and the word on another, with no variable between
  them: a string split over lines, a header's name and value in separate fields, a
  command given as a list of arguments, a site named only in an import. Also a
  variable copied into a second one.
- An Edit that carries over a line the file already holds with the address and a
  word.
- A script reached by a link, by an absolute path or from outside the working
  directory, which goes unread. Write and Edit still catch the address and an
  identity word at write time.
- A script that a touch command runs: a test runner (`pytest fetch.py`, `bun test`),
  a flag, variable or alias (`rg --pre ./fetch.py`, `GH_PAGER=./fetch.py gh`), zsh's
  `=(...)` or PowerShell's `Get-Content (python fetch.py)`.
- A script named only in a git or gh command, even one it runs: `git bisect run
  ./fetch.py`, `git commit -m "$(python3 fetch.py)"`, or `gh pr create --body
  "$(python3 fetch.py)"`.
- A script that a git or touch command's stray quote or unclosed heredoc runs over,
  since an ambiguous spelling goes unread (`git log --grep=don't`, `$'it\'s'`,
  `<<EOF-1` or a lone carriage return, then `./fetch.py`), or one on the opening line
  of git's or gh's heredoc.
- A file reached through imports or `make`, or a name that is not read against the
  session's directory, such as after a `cd`, or written `~/x.py` or `$DIR/x.py`, or
  one with a space or a sign such as `+`.
- A client not named here, or one that sets the header in another way, such as a
  PowerShell hashtable splatted with a `User` key.
- Any encoding other than one pass of percent-encoding, and a non-ASCII address
  percent-encoded.
- A nested or other repository's own git identity, since a `cd` does not move the
  project root, and an address that git is not configured with.
- A worktree's or submodule's own identity, that of a repository above the project
  root, and one set through `includeIf` or a repository's include.
- Git's address anywhere inside a git or gh command: `git -c http.userAgent=...`,
  `gh api -H`, a substitution in one, the rest of its heredoc's opening line, or what
  its stray quote or backslash runs over.
- The address only in a WebFetch `prompt`. WebSearch, the browser tools and the
  local read tools are not checked.

The account's address is `contextEmail` of `$.session.identity()`: the one the context
hands the model, or keeps from it. Where there is none, it is `email`.

## Who reads the identity

The engine answers `$.session.identity()` alike for every caller. This mod's hook
on `session.identity` goes by the caller's tier:

- `user`: refused. The call resolves with `deny`.
- `builtin`: answered whole, this mod's own read included.
- Any other: answered less `contextEmail`, pin or no pin. `email`, the pinned
  account's, is left as it is, and so are `accountId` and `accountCreatedAt`.

The field is left off that caller's own answer. A hook above this one still
sees it on a built-in's read.

Where the hook fails, its `.catch` refuses.

By design, without `sec-default` a person's hook sits above this one and can see
or answer the call, and with this mod off too a person's mod is answered. The
address already reaches it at `prompt.context`. What it sees includes
`accountId` and `accountCreatedAt` and, under a pin, the organization's fields
and the pinned `email`.

## What turns it off

- `/plugin disable`, or `"cc-plugin-privacy@builtin": false` under
  `enabledPlugins` in user, `--settings` or managed settings. A repository's
  settings do not.
- A server-side switch, read once per session.
- A hook of an installed plugin, which sits above this one: on `tool.check` it
  may overrule the refusal, and on `session.identity` it may answer in this
  mod's place or, from a managed tier, continue past it.
- A session where no hooks module loads, where `hooks/register.ts` does not run.
